Loading

All resources

Every use case, tutorial, and course in Claude Academy, in one place.

331 resources

AI capabilities and limitations

Build an accurate mental model of what large language models can and cannot do: next-token prediction, knowledge, working memory, steerability, and context limits.

Course13 lessons · 1 quiz3.5 hr

AI Fluency for builders

This course empowers builders to develop AI fluency — increasing impact and efficiency while staying true to what it means to own the full arc from problem to shipped solution.

Course9 lessons · 1 quiz3 hr

AI Fluency for creative work

This course empowers creative professionals to develop AI fluency, making intentional, analysis-driven decisions about AI use in their creative practice while protecting what makes their work theirs.

Course8 lessons · 1 quiz5 hr

AI Fluency for educators

Helps faculty, instructional designers, and education leaders apply the 4D AI Fluency framework to course design, learning materials, and teaching practice.

Course4 lessons · 1 quiz1.5 hr

AI Fluency for nonprofits

Build practical AI collaboration skills for nonprofit work using the 4D Framework: Delegation, Description, Discernment, and Diligence. Covers research, writing, data analysis, and organization-wide AI adoption while staying true to your mission and values.

Course9 lessons · 1 quiz4 hr

AI Fluency for pK-12 Train the Trainer

This course empowers pK–12 educators to lead AI fluency training for their colleagues — equipping them with a ready-to-run workshop kit grounded in the 4D Framework, while staying true to educators' mission and values.

Course4 lessons45 min

AI Fluency for pK–12 educators

Helps pK-12 educators build practical AI fluency through the 4D Framework, supporting student learning while staying true to their mission and values. Created in partnership with Teach For America.

Course10 lessons · 1 quiz3 hr

AI Fluency for Scientists (beta)

A structured program that teaches you how to approach your work in an AI-fluent way.

Course40 lessons3 hr

AI Fluency for small businesses

Helps small business owners and staff build practical AI collaboration skills using the 4D Framework: Delegation, Description, Discernment, and Diligence. Applies the framework to everyday business tasks like research, customer data, and operations while staying true to your mission and values.

Course8 lessons · 1 quiz3.5 hr

AI Fluency for students

Helps students build AI fluency skills for learning, career planning, and academic success through responsible AI collaboration. Applies the 4D framework (delegation, description, discernment, diligence) to student life.

Course5 lessons · 1 quiz3 hr

AI Fluency: Framework and foundations

Learn to collaborate with AI effectively, efficiently, ethically, and safely using the 4D framework: Delegation, Description, Discernment, and Diligence.

Course14 lessons · 1 quiz4 hr

Building effective human-agent teams (beta)

Explore the benefits of moving from single-player to multiplayer AI and learn how to prepare your team for the shift.

Course5 lessons · 1 quiz45 min

Building with the Claude API

The full spectrum of working with Anthropic models using the Claude API: prompting, tool use, RAG, agents, MCP, and production patterns.

Course67 lessons · 8 quizzes9 hr

Claude 101

Learn to use Claude for everyday work, from your first conversation and effective prompting to projects, artifacts, skills, and connected tools.

Course13 lessons · 1 quiz2.5 hr

Claude Code 101

Use Claude Code on your codebase, so tasks that took an afternoon can fit in one session.

Course12 lessons · 1 quiz1.5 hr

Claude Code in action

Run long, hands-off Claude Code sessions you can trust: steer, configure, automate, and verify

Course9 lessons · 1 quiz1 hr

Claude on Google Cloud

Working with Anthropic models through Google Cloud's Agent Platform: setup, prompting, tool use, RAG, agents, and production deployment patterns.

Course66 lessons · 9 quizzes8.5 hr

Claude Platform 101

Build on the Claude Platform from your first API call, so Claude can become part of your product.

Course13 lessons · 1 quiz1.5 hr

Claude with Amazon Bedrock

Integrating and deploying Claude through Amazon Bedrock: API implementation, tool use, RAG pipelines, agents, and production-ready applications on AWS.

Course65 lessons · 8 quizzes8 hr

Deploying Claude Enterprise with confidence: The five decisions that shape your rollout

Make the five decisions that shape how Claude works for your organization — Structure & Identity, Access, Governance, Spend, Visibility — and record them in the rollout plan you keep.

Course14 lessons · 1 quiz2.5 hr

Introduction to agent skills

Teach Claude Code your standards once with skills, so it applies them consistently.

Course6 lessons1 hr

Introduction to Claude Cowork

Delegate multi-step work to Claude in Cowork: set up workspaces, give context, run task loops, and use plugins for research, documents, and browser tasks.

Course14 lessons · 1 quiz2.5 hr

Introduction to Claude Tag

Claude Tag brings Claude into your team's Slack workspace. Learn where to hand it work, how to steer and correct it, and the habits that help you and your team get more from it over time.

Course11 lessons · 1 quiz2.5 hr

Introduction to evals

Build a small eval on your own data to choose a Claude model and prompt from evidence.

Course4 lessons · 1 quiz1 hr