Courses
Courses on working with AI, building with Claude, and the Model Context Protocol (MCP).
Start your journey
Claude 101
13 lessons · 1 quiz2.5 hrCompletion badge
13 lessons · 1 quiz2.5 hr
Claude Code 101
12 lessons · 1 quiz1.5 hrCompletion badge
12 lessons · 1 quiz1.5 hr
Introduction to Claude Cowork
14 lessons · 1 quiz2.5 hrCompletion badge
14 lessons · 1 quiz2.5 hr
Introduction to Claude Tag
11 lessons · 1 quiz2.5 hrCompletion badge
11 lessons · 1 quiz2.5 hr
Claude Platform 101
13 lessons · 1 quiz1.5 hrCompletion badge
13 lessons · 1 quiz1.5 hr
Learn the products
Claude Code in action
9 lessons · 1 quiz1 hrCompletion badge
9 lessons · 1 quiz1 hr
Introduction to Model Context Protocol
10 lessons · 1 quiz1 hrCompletion badge
10 lessons · 1 quiz1 hr
Model Context Protocol: Advanced topics
11 lessons · 1 quiz1.5 hrCompletion badge
11 lessons · 1 quiz1.5 hr
Introduction to subagents
4 lessons45 min
Introduction to agent skills
6 lessons1 hr
The AI-native SDLC playbook
14 lessons1.5 hr
Deploying Claude Enterprise with confidence: The five decisions that shape your rollout
14 lessons · 1 quiz2.5 hrCompletion badge
14 lessons · 1 quiz2.5 hr
Become AI fluent
AI Fluency: Framework and foundations
14 lessons · 1 quiz4 hrCompletion badge
14 lessons · 1 quiz4 hr
AI capabilities and limitations
13 lessons · 1 quiz3.5 hrCompletion badge
13 lessons · 1 quiz3.5 hr
Building effective human-agent teams (beta)
5 lessons · 1 quiz45 minCompletion badge
5 lessons · 1 quiz45 min
AI Fluency for Scientists (beta)
40 lessons3 hr
AI Fluency, for your world
For builders9 lessons · 1 quizFor creative work8 lessons · 1 quizFor educators4 lessons · 1 quizFor pK–12 educators10 lessons · 1 quizFor pK–12 Train the Trainer4 lessonsFor facilitators7 lessons · 1 quizFor nonprofits9 lessons · 1 quizFor small businesses8 lessons · 1 quizFor students5 lessons · 1 quizBuild with the API
Building with the Claude API
67 lessons · 8 quizzes9 hrCompletion badge
67 lessons · 8 quizzes9 hr
Tool use with the Messages API
9 lessons · 1 quiz1.5 hrCompletion badge
9 lessons · 1 quiz1.5 hr
Introduction to evals
4 lessons · 1 quiz1 hrCompletion badge
4 lessons · 1 quiz1 hr
Claude with Amazon Bedrock
65 lessons · 8 quizzes8 hrCompletion badge
65 lessons · 8 quizzes8 hr
Claude on Google Cloud
66 lessons · 9 quizzes8.5 hrCompletion badge
66 lessons · 9 quizzes8.5 hr