Use cases
Browse practical examples across research, writing, coding, analysis, and everyday tasks, whether you're working solo or with a team.
Claude.ai
View allClaude Cowork
View allMore ways to use Claude
View allClean up promotional emails
Claude in Chrome15 min
Compare products across sites
Claude in ChromePersonal15 min
Log sales calls to your CRM
Claude in ChromeSales10 min
Organize files in Google Drive
Claude in ChromePersonal15 min
Prepare and plan from your calendar
Claude in Chrome10 min
Pull metrics from analytics dashboards
Claude in ChromeProduct10 min